# shopping-agent/runtime-agent-sdk (package `shopping_agent_sdk`)

The shopping agent on the [Claude Agent SDK](https://pypi.org/project/claude-agent-sdk/).
The SDK runs the loop, caching, and skill loading; this package supplies the same static
prompt, skills, tool contracts, and executor as `../runtime-messages-api/`, and a console.
Choose it when your host consumes a finished turn and the SDK's loop is what you build on.

```
                 Claude Code CLI, started by the SDK
                 loop · caching · Skill tool reading .claude/skills/<flow>/SKILL.md
                            │  mcp__storefront__* calls
                            ▼
   your process   shopping_tools.py: in-process MCP server over ShoppingToolExecutor
                  agent.py: make_options() builds the options; run_turn() sends and collects
                  StorefrontBackend: MockRetail by default; yours in production
```

## Setup

`scripts/install.sh` installs this package with its dependencies;
`claude-agent-sdk` bundles the CLI it starts. Credentials: `ANTHROPIC_API_KEY`, or an
already authenticated Claude Code installation. Other platforms: `docs/deployment.md`.

## Run

```bash
python shopping-agent/runtime-agent-sdk/main.py                       # chat with the mock store
python shopping-agent/runtime-agent-sdk/main.py --once "a light tent for two under $250"
```

The console prints the reply, each presentation payload as JSON, the tools called, and
the cost. In code:

```python
from claude_agent_sdk import ClaudeSDKClient
from shopping_agent_sdk import make_options, run_turn

options, toolset = make_options(backend=MyStorefrontBackend())   # backend defaults to the mock
async with ClaudeSDKClient(options=options) as client:
    result = await run_turn(client, "I need a tent for two people", toolset=toolset)
    result.text          # the reply
    result.ui            # [{"component": ..., "payload": ...}] to render
    result.tool_calls    # tool names in call order
```

`make_options` also takes `config`, `session_id`, `user_id`, `max_turns`, and `skills_dir` (a
project's own skills directory in place of `../skills`). The toolset it returns
holds the session's provenance state and an in-memory `MemoryStore`; a host with durable
memory constructs `ShoppingToolset(memory_store=...)` itself and builds the options the way
`agent.py` does.

## What is reused

- Skills: `ensure_project_skills` links `../skills/*` into this directory's gitignored
  `.claude/skills/`, and the options allow the `Skill` tool for those names. The static
  prompt from `shopping_agent.prompt` carries the same index, plus `SKILL_TOOL_ADAPTER`
  (`commerce_common/agent_sdk.py`), which points the model at `Skill` instead of `load_skill`.
- Tools: `shopping_tools.py` registers every contract in `shopping_agent.tools.registry`
  except `load_skill`, descriptions and schemas included, and executes each call through
  `ShoppingToolExecutor`. The options allow-list those names under `permission_mode="dontAsk"`
  and mount no built-in tool besides `Skill`.
- Backend: any `StorefrontBackend`, passed to `make_options`.

## What differs from the Messages API runtime

- **UI arrives after the turn.** Presentation payloads are collected on the toolset and
  returned in `result.ui`; there is no partial-card stream.
- **Earlier models are grounded by the host.** `run_turn` runs the reads the grounding rules
  call for and appends the results to the message; the terms rule stays a prompt rule.
- **Turn close is a hook.** On an earlier model, a post-tool-batch hook ends the turn on its
  chips; on an older CLI the model writes a closing line instead.
- **No Session context block.** The profile, saved memory, and cart arrive in the
  `get_preferences` result, and two tool descriptions are adapted to say so.
- **Not applied here.** Memory extraction (call `toolset.memory`), `thinking_mode` (the
  effort is passed as `options.effort`), and `enable_web_search` (add the CLI's web tool).
- **No stray context.** `make_options` stops the CLI from loading any `CLAUDE.md` above the
  working directory.
- **Messages go as written.** `make_options` sets `verbatim_prompts` and turns file mentions
  off, so the CLI sends user text to the model unchanged.
- **Platform selection.** The CLI's environment; see [`docs/deployment.md`](../../docs/deployment.md).

## Tests

`pytest shopping-agent/runtime-agent-sdk/tests` calls the registered tools in-process and
needs no credentials; the suite also compares the registered tool surface with
`shopping_agent.tools.registry`, so this package cannot drift behind the core.
